---
title: Model cards
url: https://platform.claude.com/docs/en/resources/overview
description: Model cards with detailed documentation for Claude models.
---

<CardGroup cols={3}>
  <Card title="Claude Opus 5.6 and Sonnet 5.6 System Card" icon="file" href="https://www.anthropic.com/document/claude-opus-5-6-sonnet-5-6-system-card">
    Detailed documentation of Claude Opus 5.6 and Claude Sonnet 5.6.
  </Card>

  <Card title="Claude Fable 5.2 and Mythos 5.2 System Card" icon="file" href="https://www.anthropic.com/document/claude-fable-5-2-mythos-5-2-system-card">
    Detailed documentation of Claude Fable 5.2 and Claude Mythos 5.2.
  </Card>

  <Card title="Claude Haiku 5.5 System Card" icon="file" href="https://www.anthropic.com/document/claude-haiku-5-5-system-card">
    Detailed documentation of Claude Haiku 5.5.
  </Card>

  <Card title="Claude Sonnet 5.5 System Card" icon="file" href="https://www.anthropic.com/document/claude-sonnet-5-5-system-card">
    Detailed documentation of Claude Sonnet 5.5.
  </Card>

  <Card title="Claude Opus 5.5 System Card" icon="file" href="https://www.anthropic.com/claude-opus-5-5-system-card">
    Detailed documentation of Claude Opus 5.5.
  </Card>

  <Card title="Claude Fable 5.1 and Mythos 5.1 System Card" icon="file" href="https://www.anthropic.com/claude-fable-5-1-mythos-5-1-system-card">
    Detailed documentation of Claude Fable 5.1 and Claude Mythos 5.1.
  </Card>

  <Card title="Claude Opus 5 System Card" icon="file" href="https://www.anthropic.com/claude-opus-5-system-card">
    Detailed documentation of Claude Opus 5.
  </Card>

  <Card title="Claude Sonnet 5 System Card" icon="file" href="https://www.anthropic.com/claude-sonnet-5-system-card">
    Detailed documentation of Claude Sonnet 5.
  </Card>

  <Card title="Claude Fable 5 and Mythos 5 System Card" icon="file" href="https://www.anthropic.com/claude-fable-5-mythos-5-system-card">
    Detailed documentation of Claude Fable 5 and Claude Mythos 5.
  </Card>

  <Card title="Claude Opus 4.8 System Card" icon="file" href="https://www.anthropic.com/claude-opus-4-8-system-card">
    Detailed documentation of Claude Opus 4.8.
  </Card>

  <Card title="Claude Opus 4.7 System Card" icon="file" href="https://www.anthropic.com/claude-opus-4-7-system-card">
    Detailed documentation of Claude Opus 4.7.
  </Card>

  <Card title="Claude Mythos Preview System Card" icon="file" href="https://www.anthropic.com/claude-mythos-preview-system-card">
    Detailed documentation of Claude Mythos Preview.
  </Card>

  <Card title="Claude Sonnet 4.6 System Card" icon="file" href="https://www.anthropic.com/claude-sonnet-4-6-system-card">
    Detailed documentation of Claude Sonnet 4.6.
  </Card>

  <Card title="Claude Opus 4.6 System Card" icon="file" href="https://www.anthropic.com/claude-opus-4-6-system-card">
    Detailed documentation of Claude Opus 4.6.
  </Card>

  <Card title="Claude Opus 4.5 System Card" icon="file" href="https://www.anthropic.com/claude-opus-4-5-system-card">
    Detailed documentation of Claude Opus 4.5.
  </Card>

  <Card title="Claude Haiku 4.5 System Card" icon="file" href="https://www.anthropic.com/claude-haiku-4-5-system-card">
    Detailed documentation of Claude Haiku 4.5.
  </Card>

  <Card title="Claude Sonnet 4.5 System Card" icon="file" href="https://www.anthropic.com/claude-sonnet-4-5-system-card">
    Detailed documentation of Claude Sonnet 4.5.
  </Card>

  <Card title="Claude Opus 4.1 System Card" icon="file" href="https://www.anthropic.com/claude-opus-4-1-system-card">
    Detailed documentation of Claude Opus 4.1.
  </Card>

  <Card title="Claude 4 System Card" icon="file" href="https://www.anthropic.com/claude-4-system-card">
    Detailed documentation of Claude 4 models.
  </Card>

  <Card title="Claude Sonnet 3.7 System Card" icon="file" href="https://www.anthropic.com/claude-3-7-sonnet-system-card">
    System card for Claude Sonnet 3.7 with performance and safety details.
  </Card>

  <Card title="Claude Haiku 3.5 and Sonnet 3.5 System Card" icon="file" href="https://www-cdn.anthropic.com/c7822cdc35ad788ec87e14b3a9d45010f1f86c38.pdf">
    Detailed documentation of Claude Haiku 3.5 and Claude Sonnet 3.5.
  </Card>

  <Card title="Claude 3 Model Card" icon="file" href="https://www.anthropic.com/claude-3-model-card">
    Detailed documentation of Claude 3 models including the latest 3.5 addendum.
  </Card>

  <Card title="Claude 2 Model Card" icon="file" href="https://www.anthropic.com/claude-2-model-card">
    Detailed documentation of Claude 2 models.
  </Card>
</CardGroup>